AI's impact and your discipline
AI's impact and your discipline
This video examines how AI impacts different disciplines in unique ways across curriculum, pedagogy, and assessment. It emphasizes that your disciplinary expertise—understanding your field's core values, methods, and ways of thinking—is essential for navigating these disruptions. The video explores three key questions: What gets automated in your field? Where does human-AI partnership add the most value? How do we prepare students to manage and remain accountable for AI systems in their future careers? It acknowledges that disruption isn't uniform—perhaps your curriculum stays stable while assessments transform, or your pedagogy evolves while core content remains constant. The video provides frameworks for analyzing these impacts, emphasizing that some disruptions are opportunities to leverage while others are problems to solve, and your expertise determines which is which.
Key takeaways
- AI impacts curriculum, pedagogy, and assessment differently across disciplines
- Your disciplinary, pedagogical, and assessment expertise are the foundation for meaningful AI integration
- Understanding what gets automated, where partnership adds value, and how to maintain accountability is crucial
- Impact and disruption patterns vary—some areas transform while others remain stable
- AI Fluency amplifies rather than replaces disciplinary expertise
Exercises
This exercise helps you systematically analyze AI's impact on your discipline and articulate your position. The timing is just a reference - take your time and make your conversations meaningful.
Exploring AI's Impact on Your Curriculum
Estimated time: 10 minutes.
Start a conversation with Claude (or continue from previous lessons):
Setting up the conversation:
- Provide the AI with the transcripts from this course
- Share your teaching and disciplinary context and explain you're analyzing AI's impact on your specific discipline
- Tell the AI you'll be creating a position paper that articulates your perspective on these changes
Exploring curriculum disruption:
- Explore with the AI which routine tasks in your field AI currently automates or may likely automate soon
- Discuss how these automations may change which foundational concepts become more or less important for students
- Work through specific examples of when students ask "Why learn XYZ when AI can do it?" and develop compelling, discipline-specific answers
- Identify which human skills become even more crucial as AI handles routine work
- Consider where human-AI collaboration could add the most value in your field
- Discuss what new competencies students need to work effectively with AI in your discipline
What's next
In the next lesson, we'll focus on applying your disciplinary knowledge to make the AI Fluency Framework specific to your field. You'll work with colleagues to develop discipline-specific applications of the 4Ds.