Loading

Welcome & approaches to teaching AI Fluency

Lesson 130 min
In this lessonBy the end, you’ll be able to
  • Select and adapt teaching approaches for teaching the AI Fluency Framework to your students
  • Design learning experiences using linear, non-linear, focused, or loop-based approaches

Welcome & approaches to teaching AI Fluency

Loading

Welcome & approaches to teaching AI Fluency

SummaryTranscript

This video welcomes educators who have already been working with the AI Fluency Framework and are ready to teach it to others. It covers the structure of the course and introduces four distinct approaches for teaching the AI Fluency Framework: the linear approach (moving step-by-step from Delegation through Description, Discernment, to Diligence), the non-linear approach (starting anywhere and moving flexibly between competencies), the focused approach (deep diving into a single competency), and the two-loops approach (teaching the framework as nested strategic and tactical processes). The video emphasizes that the AI Fluency Framework operates on two levels, as it both describes what happens when people work with AI and guides them toward better practices. Understanding this dual nature is crucial for teaching, as students need to grasp both how AI interactions work and how to improve them.

Key takeaways

  • The AI Fluency Framework serves as both a descriptive model and a normative guide for AI interaction
  • Four teaching approaches offer different entry points suited to different student contexts and learning objectives
  • The linear approach works best for beginners who need structure and sequential building of skills
  • More experienced students benefit from non-linear or loop-based approaches that reflect real-world complexity, or focused approaches that provide greater depth
  • Your choice of approach should match your students' readiness, available time, and learning goals

Exercises

This exercise helps you establish your teaching context and explore how each approach might work for your students.

Mapping Your Teaching Context

Estimated time: 10 minutes.

Start a conversation with Claude (for convenience, we will refer to Claude in many of these examples. However, there is nothing in this course that requires you to use any specific language model or any particular company’s product. You can work with whichever is your preferred AI assistant or indeed a combination of several different models/products.)

Before you begin:

  • Share the fluency summary attached to this lesson with the AI so it can understand which Framework you mean
  • Share the video transcripts (see Lesson 1 resources) with the AI so they understand the four teaching approaches

Opening the conversation:

  • Begin by explaining that you're an educator preparing to teach the AI Fluency Framework
  • Share essential information about your teaching situation and course details
  • Describe your students' backgrounds (protecting personal data, of course), their typical experience with AI, and their motivations for learning
  • Discuss any specific constraints you face such as limited class time, technology access, or institutional policies

Key areas to explore with the AI:

  • Ask the AI to help you think through what makes your teaching context unique
  • Discuss your students' likely strengths and challenges when learning about AI collaboration
  • Explore what success would look like for your students after completing your instruction
  • Consider what resources and support systems you have available

Create a teaching context document:

  • Ask the AI to synthesize this discussion into a structured summary of your teaching context
  • Review this summary to ensure it captures all essential elements
  • Save this document and reuse when starting new teaching conversations (such as those in lessons 2 and 3) with your AI partner to quickly establish context

What's next

In the next lesson, we'll explore the Delegation-Diligence loop, a framework for responsible design and decision-making in AI collaboration.